# Security and data handling
Source: https://claude.com/docs/government/security/security-and-data-handling

Review how Claude for Government handles data: sandbox isolation, network traffic, approvals, connector credentials, telemetry, web search, and local storage.

> **Who this is for:** Security, compliance, and IT reviewers who are assessing Claude for Government for their agency, and administrators who need to explain the product's runtime behavior.

The answers on this page address the security and data-handling questions that come up most often during agency security review, for the [Claude Desktop application](#claude-desktop) and for the standalone [Claude Code command-line tool](#claude-code-command-line-tool), each in its own section. For assurance materials such as the security architecture overview, SOC 2 Type 2 report, and penetration testing summary, request access through the [Anthropic Trust Center](https://trust.anthropic.com).

> [!NOTE]
>
> These cases are covered on other pages:
>
> * **What each setting does**: see [Available settings](/docs/government/config/settings)
> * **Installing the app and managing it on devices**: see [Connect Claude Desktop to Claude for Government](/docs/government/deploy-desktop/configure)
> * **The admin portal and the Compliance API**: see [Organization administration](/docs/government/org-admin/overview) and [Tenant administration](/docs/government/tenant-admin/overview)
> * **What Ask Claude in the admin portal reads and keeps**: see [Ask Claude in the admin portal](/docs/government/ask-claude)

## Claude Desktop

The sections below cover the Claude Desktop application, which offers three ways to work with Claude: **Chat** for simple conversations, **Cowork** for longer tasks with a local workspace folder, and **Code** for software development. With the [**Standard** home](/docs/government/config/settings#claude-desktop-home), a message sent from the home screen [starts a Cowork session](/docs/third-party/claude-desktop/unified-claude#what-users-see-with-unified-claude) on a device that can run Cowork.

Computer use, where Claude sees the screen and controls the mouse and keyboard, isn't available in Claude Desktop on Claude for Government. The [built-in browser and Claude in Chrome](/docs/third-party/claude-desktop/browser) aren't available either. In Code, Claude can still [preview an app](https://code.claude.com/docs/en/desktop#preview-your-app) from a local development server.

### Sandbox and isolation

In Cowork, and for the file-analysis steps in Chat, the Claude Desktop application runs shell commands and model-written code inside a dedicated local virtual machine. In Claude for Government, this sandbox is always the execution path for the code and shell commands that Claude runs in Chat and Cowork. The agent loop, built-in file tools, web fetch, and the connector client run in the Claude Desktop application on the user's device. Code sessions run on the workstation itself rather than in the virtual machine, as described under [Code in Claude Desktop](#code-in-claude-desktop). For the detailed threat model and isolation design, request the security architecture overview through the [Anthropic Trust Center](https://trust.anthropic.com).

The virtual machine's traffic leaves from the device's own IP address, but endpoint security software on the device doesn't see processes inside it. On Claude Desktop 6.6395.1 or later for macOS and Windows, your agency can [run an approved vendor's endpoint detection and response (EDR) sensor inside the virtual machine](https://support.claude.com/en/articles/17828685-run-your-endpoint-detection-and-response-edr-sensor-in-claude-cowork-on-claude-desktop), in beta. Add `coworkEDRIntegration` (the path of the vendor's package on the device) and `coworkEDRIntegrationVendor` (the vendor's ID) beside `bootstrapUrl` in your computer-level [macOS](/docs/government/deploy-desktop/configure#macos) profile or machine-wide [Windows](/docs/government/deploy-desktop/configure#windows) policy. The sensor can send prompts, files, and Claude's responses to your EDR vendor, and [**Allowed network hosts**](/docs/government/config/settings#allowed-network-hosts) doesn't limit its traffic.

Shell commands that Claude runs in the sandbox work on the folders the user has attached, a scratch area, and read-only reference material (such as skill and plugin directories). Shell commands cannot work on the rest of the user's files.

* **Attached folders.** When a user attaches a local folder to a Cowork session, the entire folder is made available to that session's sandbox as a filesystem mount, so changes Claude makes are written directly to the folder on disk. For mapped drives, see [Network drives on Windows](/docs/third-party/claude-desktop/local-access#network-drives-on-windows).
* **Attached files.** Files the user attaches individually to a conversation are copied or hard-linked into a per-conversation uploads directory and mounted read-only; where the filesystem hard-links, edits to the original file while the conversation is open can be visible to it.
* **Folder restrictions.** Administrators can restrict which local folders users may attach with **Allowed workspace folders** on the [Config](/docs/government/config/settings#allowed-workspace-folders) page. The desktop client then refuses folders outside that list in the workspace picker, in requests Claude makes during a session, and in Claude's file tools. In Cowork, Claude's file tools may read and write in the listed folders. See [Desktop and filesystem access](/docs/third-party/claude-desktop/local-access) for how folder scoping is enforced.
* **File analysis in Chat.** Claude opens some attachment types, such as Excel and PowerPoint, by running code inside the sandbox. See [**Advanced file analysis in Chat**](/docs/government/config/settings#advanced-file-analysis-in-chat). You do not need to make Cowork available to get this capability. See [Chat in Claude Desktop](/docs/third-party/claude-desktop/chat#advanced-file-analysis) for how Chat handles file attachments.

### Code in Claude Desktop

Code sessions use Claude Code built into the desktop application and run on the user's workstation itself, not in the virtual machine. The shell commands Claude runs during a Code session execute on the workstation's own operating system under the user's own account.

On macOS and Linux, those shell commands run inside an operating-system-level sandbox that the application builds from your organization's **Allowed network hosts** and **Allowed workspace folders** settings on the [Config](/docs/government/config/settings#allowed-network-hosts) page. The sandbox is in place whenever either setting restricts access, which the default configuration does. Inside the sandbox, a command can create or change files in the session's folder, the other folders **Allowed workspace folders** permits, and temporary locations. Unless [**Block reads outside workspace folders**](/docs/government/config/settings#block-reads-outside-workspace-folders) (Claude Desktop 1.46388.1 or later) is on, it can read any file on the device that the user's account can open. By default it runs without asking the user first. A user can [exempt specific commands from this sandbox](https://code.claude.com/docs/en/sandbox-setup#run-commands-outside-the-sandbox-with-excludedcommands) in a Claude Code settings file, and an exempted command runs outside the sandbox under the [permission mode](https://code.claude.com/docs/en/permission-modes) the user selects for the session. In their own Claude Code settings, a user can also [widen which files sandboxed commands can read or change](https://code.claude.com/docs/en/settings-reference#sandbox-filesystem). The sandbox limits Claude, not a user who chooses to loosen it.

* **Windows.** On Windows, there is no operating-system-level sandbox for Code sessions. Shell commands run directly on the device under the [permission mode](https://code.claude.com/docs/en/permission-modes) the user selects for the session and under your agency's own endpoint and network controls. The **Allowed network hosts** and **Allowed workspace folders** settings do not confine what those commands can reach, read, or change.
* **Linux.** On Linux, the sandbox requires the `bubblewrap` and `socat` packages, so install both on each workstation as described under [Prerequisites](https://code.claude.com/docs/en/sandbox-setup#set-up-linux-and-wsl2) in the Claude Code documentation. If either package is missing or the sandbox cannot start, shell commands can run outside it, as they do on Windows.
* **Container workspaces.** In container-based Linux environments, such as cloud development workspaces, the sandbox can fail to start, and shell commands in Code sessions can then fail with a `bwrap` error. To run Code sessions there, set **Shell command sandbox** to **Off** under **Advanced settings** in the **Claude Code** section of the [Config](/docs/government/config/settings#shell-command-sandbox) page, at the level that applies to the members who work in those environments, such as a [directory group](/docs/government/config/overview#group-specific-settings). **Off** applies to those members on every device they use, not only in the container workspaces. It reaches their Code sessions where your organization's [Claude Code settings](/docs/government/config/settings#claude-code) do. Shell commands in those Code sessions then run without the sandbox, under the permission mode the user selects for the session, as they do on Windows, and the **Allowed network hosts** and **Allowed workspace folders** settings no longer confine what those commands can reach or change. **Off** also turns the sandbox off in those members' sessions in the Claude Code command-line tool.
* **The terminal.** Claude's terminal tools type commands into the Code tab's terminal, which is the user's own shell (PowerShell on Windows). The app asks the user to approve each of those commands by default, and they run as the user, outside any sandbox. On macOS and Linux, Claude Desktop 4.23118.0 or later offers these tools in local sessions only where neither **Allowed network hosts** nor **Allowed workspace folders** restricts access. Administrators can turn these terminal tools off with the **Terminal panel tools** card on the [Config](/docs/government/config/settings#terminal-panel-tools) page. The [**Blocked shell commands**](/docs/government/config/settings#blocked-shell-commands) list does not block commands Claude types into the terminal, but the **Require approval for each command** sub-setting on the **Shell commands** card applies to them in every permission mode.
* **Folders and approval.** On every operating system, the application starts a Code session only in a folder that **Allowed workspace folders** permits when that setting is configured, and Claude's file reading and editing tools then refuse files outside the permitted folders, apart from files that Claude Code keeps for the session and reads of plugin files. Administrators can also require a prompt before Claude uses its shell tool, with the [**Require approval for each command**](/docs/government/config/settings#require-approval-for-each-command) sub-setting on the **Shell commands** card.
* **Remote and WSL sessions.** Code sessions in Claude for Government run on the local workstation by default. SSH remote sessions are off unless your agency allows specific hosts in Claude Code's managed settings on the device; see [Interaction with Claude Code managed settings on the device](/docs/third-party/claude-desktop/ssh-access#interaction-with-claude-code-managed-settings-on-the-device). On Windows devices set up through device management, Code sessions inside a Windows Subsystem for Linux (WSL) distribution are [off by default](/docs/third-party/claude-desktop/configuration#disablewslsessions).
* **Local sockets.** A command that talks to a local agent through a socket, such as git signing a commit with a key held in an SSH agent or a hardware-backed key manager, cannot reach that agent from inside the sandbox. On macOS, a user who needs such a command to work can list the agent's socket path under `sandbox.network.allowUnixSockets` in their Claude Code settings file, which keeps the command inside the sandbox. Every sandboxed command in that user's Code sessions can then ask the agent to sign or authenticate. A sandboxed command can change files that git runs during a commit, such as hook scripts kept in the working tree, and a `git commit` exempted with `sandbox.excludedCommands` runs that code outside the sandbox. See [Sandbox settings](https://code.claude.com/docs/en/settings-reference#sandbox-settings) in the Claude Code documentation.

See [how your configuration reaches Code sessions](/docs/third-party/claude-desktop/code#how-configuration-reaches-a-code-session).

If your agency also deploys Claude Code's own managed settings to the same devices:

* **Where your organization's [Claude Code settings](/docs/government/config/settings#claude-code) reach Code sessions**: Claude Code uses them instead of the Claude Code policy in those managed settings, such as hooks and permission rules, apart from the [keys Claude Code reads from every admin source](https://code.claude.com/docs/en/managed-settings#keys-read-from-every-admin-source). The restrictions Claude Desktop [applies as managed policy](/docs/third-party/claude-desktop/code-keys#applied-as-managed-policy) also apply, except where your organization's settings override them.
* **Where they don't**: whether the restrictions Claude Desktop [applies as managed policy](/docs/third-party/claude-desktop/code-keys#applied-as-managed-policy), the sandbox included, still apply beside those managed settings depends on their `parentSettingsBehavior`. [Interaction with Claude Code's own managed settings](/docs/third-party/claude-desktop/code#interaction-with-claude-code%E2%80%99s-own-managed-settings) explains each value.

### Network egress, required domains, and proxies

You manage the egress allowlist with the **Allowed network hosts** setting on the [Config](/docs/government/config/settings#allowed-network-hosts) page.

For configuration and model inference, the application reaches the Claude for Government service hostname provided to your agency during onboarding. Sign-in happens in the user's default browser, which must reach that same hostname, the Claude for Government sign-in service (a separate host that your Anthropic representative provides), and your agency's identity provider. See the network prerequisites in [Connect Claude Desktop to Claude for Government](/docs/government/deploy-desktop/configure#network-access). Claude for Government does not publish IP addresses for its service and sign-in hosts. The [IP addresses](https://platform.claude.com/docs/en/api/ip-addresses) page in the Claude API documentation covers the Claude API, not the Claude for Government hosts. Anthropic-bound telemetry endpoints are not contacted in Claude for Government. The app also reaches the hosts listed under Non-essential services in [Required egress paths](/docs/third-party/claude-desktop/telemetry#required-egress-paths). If traffic is blocked, the app will run without icons, previews, and widgets.

* **Does Claude for Government depend on claude.ai or anthropic.com?** Sign-in, configuration, and model inference do not: none of the hosts they use are under either domain. Blocking `*.claude.ai` and `*.anthropic.com` leaves sign-in and inference working. Blocking `*.claude.ai` also blocks `downloads.claude.ai`, which prevents Chat conversations, Cowork tasks, and Code sessions from starting on devices installed with the standard installer unless the app has already downloaded the components they need from that host. App updates often change one or both of those components, and the sandbox virtual machine that runs shell commands in Cowork and Advanced file analysis in Chat then cannot start until the app has downloaded the new versions from that host. Devices installed with the offline installer variant, which includes those components, are not affected. On Claude Desktop versions earlier than 1.37937.0, [web fetch in Code sessions](/docs/third-party/claude-desktop/web-tools#web-fetch) first sends the page's hostname to `api.anthropic.com` and fails where that host is blocked. Automatic application updates use hosts under these domains, so an agency that blocks these domains distributes updates itself, as described under [Automatic updates](/docs/government/deploy-desktop/configure#automatic-updates). The hosts are listed under Auto-updates in [Required egress paths](/docs/third-party/claude-desktop/telemetry#required-egress-paths). See [**Block automatic updates**](/docs/government/config/settings#block-automatic-updates) and [**Restart deadline for updates**](/docs/government/config/settings#restart-deadline-for-updates). A personal Claude account cannot sign in to Claude for Government, and a Claude for Government account cannot sign in to `claude.ai`, so there is no shared sign-in surface to restrict.
* **Egress allowlist.** The allowlist governs outbound network access from the shell commands and package installs of Cowork sessions, which run in the sandbox virtual machine, from the sandboxed shell commands of Code sessions on macOS and Linux (see [Code in Claude Desktop](#code-in-claude-desktop)), and from the host-side web fetch tool in Chat and Cowork. It does not govern web search (which routes through the Claude for Government service) or connector traffic (covered under [Connectors](#connectors) below). When the list is empty or unset, package installs and page fetches from those tools fail. On Claude Desktop versions earlier than 2.37337.0, those tools can still reach the Claude for Government service address and, if you have set a **Telemetry endpoint** on the [Config](/docs/government/config/settings#telemetry-endpoint) page, that collector's host. The list accepts exact hostnames, wildcard patterns such as `*.example.com`, or `*` to allow all outbound traffic. See [Web search and web fetch](/docs/third-party/claude-desktop/web-tools) for the full allowlist semantics.
* **Proxies.** The desktop application [follows the operating system's proxy settings](/docs/third-party/claude-desktop/network-proxy), including PAC URLs. Where no proxy settings reach the Cowork sandbox, as on Linux, its commands connect directly. See [Network proxy](/docs/third-party/claude-desktop/network-proxy#traffic-that-bypasses-the-app-proxy) for the traffic that bypasses the proxy. TLS inspection at your proxy should work; validate this in your environment before rollout. Web search requests pass through your proxy to the Claude for Government service, and the service's onward call to the search provider originates from inside the FedRAMP High boundary.

### Approvals and Auto mode

By default, Claude for Government prompts the user for connector actions, except, in Claude Desktop 20.3155.0 or later, for [some read-only tools](/docs/third-party/claude-desktop/configuration#read-only-tools-that-run-without-a-prompt) such as those of the Microsoft 365 connector. It also prompts for each web search, and, in Cowork, when Claude asks to add another folder to the session. In Chat and Cowork, Claude's file tools do not write outside the attached folders, the session's working folder, [memory](/docs/third-party/claude-desktop/data-storage#memory), and the folders listed in [**Allowed workspace folders**](/docs/government/config/settings#allowed-workspace-folders). In Chat and Cowork, shell commands run without a prompt because they run inside the sandbox virtual machine. Web page fetches run without a prompt in both Chat and Cowork and are checked against the [egress allowlist](#network-egress-required-domains-and-proxies).

For most tools, users who see an approval prompt can choose **Always allow**, which suppresses that prompt for them going forward. Turning on the **Require approval for each search**, **Require approval for each fetch**, or **Require approval for each command** sub-setting on the **Web search**, **Web fetch**, or **Shell commands** card stops **Always allow** from suppressing that tool's prompts. In Chat on Claude Desktop versions earlier than 2.110.0, every shell command prompts regardless.

By default, members cannot switch to [Auto mode](https://code.claude.com/docs/en/permission-modes), which Cowork shows as **Automatically approve**. When an administrator sets the **Auto mode** setting to **Allowed** on the [Config](/docs/government/config/settings#auto-mode) page, Claude Desktop offers it in Cowork and in Code sessions, and members can switch the Claude Code command-line tool to it. New Code sessions in Claude Desktop 2.9939.2 or later and new interactive sessions in the Claude Code command-line tool 2.1.283 or later then start in it on models that support Auto mode, unless another mode is chosen. Cowork does not offer a bypass-permissions mode. For Code sessions and the command-line tool, see [**Bypass-permissions mode**](/docs/government/config/settings#bypass-permissions-mode).

* **Connectors an administrator adds.** For each connector an administrator adds, the administrator can switch individual tools on or off under **Tool policy**. A tool that is on [needs approval](/docs/third-party/claude-desktop/configuration#tool-permissions-for-managed-mcp-servers) each time Claude uses it, with no lasting approval offered. A tool that is off is blocked. Users' controls for both are locked. Tools that are not listed in a connector's **Tool policy**, including tools the server adds later, have no rule from the organization: when Claude uses one, the user's own choices decide whether it asks first. A tool with the [**Widget tool** badge](/docs/government/connectors/overview#widget-tools) is treated as not listed while it is on. A connector's widgets can use unlisted tools without asking the user.
* **[Microsoft 365 connector](/docs/government/connectors/microsoft-365).** The connector is read-only unless an administrator selects write permissions under [**Access**](/docs/government/connectors/microsoft-365#write-access) on the **Microsoft 365** card. Apart from [**Optional tools**](/docs/government/connectors/microsoft-365#optional-tools), the card has no per-tool setting.
* **Can individual shell commands be allowlisted enterprise-wide?** Not in Chat or Cowork. Administrators can turn the built-in **Web search**, **Web fetch**, and **Shell commands** tools on or off, or require approval for them, but cannot allowlist individual commands within those tools. In Code sessions, the [Claude Code](/docs/government/config/settings#claude-code) section has no list of allowed commands. Permission rules in a Claude Code managed-settings file on the device can allow individual commands, but they apply in Code sessions only where your organization's Claude Code settings don't reach them, as [Code in Claude Desktop](#code-in-claude-desktop) describes.
* **Can Auto mode be disabled when a sensitive connector is attached?** Not for one connector alone. To keep Claude from using tools of a connector that an administrator adds, switch those tools off under **Tool policy** on the [Config](/docs/government/config/settings#tool-and-connector-cards) page.

See [Connector tool policies for members](/docs/government/config/plugins-and-connectors#connector-tool-policies-for-members), [Tool and connector cards](/docs/government/config/settings#tool-and-connector-cards), and [Connectors](/docs/government/connectors/overview) for the available settings.

### Connectors

Connectors are called from the desktop application, outside the sandbox. The [built-in Microsoft 365 connector](/docs/government/connectors/microsoft-365#allow-outbound-network-access) and [administrator-added connectors](/docs/government/connectors/overview) call their endpoints directly from the user's device, through the system proxy where one is configured. OAuth tokens for both are stored encrypted on each user's device using operating system encryption (macOS Keychain on Mac, DPAPI on Windows). A user's sign-in to a server that a plugin declares is stored differently, and on Windows and Linux it is not encrypted: see [Credentials](/docs/third-party/claude-desktop/data-storage#credentials). For administrator-added connectors, the bearer header entered on the Config page is delivered to each user's desktop.

The **Let members add their own connectors** switch on the Config page controls whether end users can add local MCP servers of their own in Claude Desktop, under **Settings**, then **Developer**. It is off by default, as described under [Let members add their own connectors](/docs/government/config/settings#let-members-add-their-own-connectors). The [**Let members add plugin marketplaces**](/docs/government/config/settings#let-members-add-plugin-marketplaces) and [**Let members add their own plugins**](/docs/government/config/settings#let-members-add-their-own-plugins) switches on the Config page are off by default. Both need Claude Desktop 1.37937.0 or later; on earlier versions members can add marketplaces and plugins. Hook commands and local MCP servers run as programs under the user's own account, outside both the [sandbox virtual machine](#sandbox-and-isolation) and the [Code session sandbox](#code-in-claude-desktop). For the plugins an administrator adds, see [Plugins that run code](/docs/government/config/plugins-and-connectors#plugins-that-run-code).

Artifacts follow the same tool settings as Claude's direct connector calls: a connector tool that an administrator has switched off is refused, and a tool that requires approval on every use never runs from an artifact without the user's approval of that call.

### Telemetry and logging

To export telemetry to your own OpenTelemetry collector, set **Telemetry endpoint** on the [Config](/docs/government/config/settings#telemetry-endpoint) page. That export sends data only to the endpoint you configure. The **Telemetry content capture** setting on the [Config](/docs/government/config/settings#telemetry-content-capture) page adds prompt, response, and tool content to the export for the categories you select, and nothing is selected by default.

* **What does the service record about Claude Desktop setups?** The Claude for Government service records the app version, operating system, and installer type that each user runs. It logs counts of them by organization, so that Anthropic can see which organizations an update could affect. It also counts the names, not the values, of any [configuration profile](/docs/government/deploy-desktop/configure#deploy-to-your-fleet) settings that the app reports.
* **Is there an inline DLP or inspection point?** No. Claude for Government does not include an inline content-inspection or DLP gate. Claude for Government doesn't support routing Claude Desktop through an LLM gateway that your agency runs, and it doesn't issue API keys for model requests. The available inspection points are your own network proxy, which sees the traffic routed through it, and the desktop's OpenTelemetry export, which sends tool-call metadata (tool name, connector, outcome, duration, and approval status) to your collector for after-the-fact review. See [Export telemetry to your collector](/docs/third-party/claude-desktop/telemetry-export) for what the export can include.

Chat and Cowork sessions write a [local audit log](/docs/third-party/claude-desktop/data-storage#session-audit-log) to the user's disk recording prompt text, Claude's responses, tool inputs and results, and permission decisions. The app doesn't send that log off the device. Server-side, the [Compliance API](/docs/government/org-admin/compliance-api) records identity and configuration events but never tool calls or conversation content.

### Data storage and retention

In Claude for Government, conversation content stays on the user's device. If you select content categories in the **Telemetry content capture** setting on the [Config](/docs/government/config/settings#telemetry-content-capture) page, Claude Desktop also sends the selected prompt, response, and tool content to your own OpenTelemetry collector, and never to Anthropic. Model requests are proxied through the Claude for Government service to the model endpoint inside the FedRAMP High boundary, and the service records only per-request metadata, not content.

* **Can Anthropic view conversations?** No. Chat transcripts are stored on the user's workstation, and the Claude for Government service does not log request or response bodies. Inference requests pass through the service to the model endpoint but are not retained. For conversations from Claude for Government Web, see [Records from the web app](/docs/government/moving-from-web#records-from-the-web-app).
* **Where on the device is conversation content stored?** Conversation content lives under the [application data directory](/docs/third-party/claude-desktop/data-storage#where-data-lives) (`%LOCALAPPDATA%\Claude-3p` on Windows, `~/Library/Application Support/Claude-3p` on macOS, `~/.config/Claude-3p` on Linux). Code session transcripts live in Claude Code's own folder in the user's home directory (`~/.claude/projects`). The application does not encrypt these files itself, so encryption at rest depends on the workstation's full-disk encryption, such as BitLocker, FileVault, or LUKS. The operating system encryption that protects connector credentials, described under [Connectors](#connectors), does not apply to conversation content. A crash can also leave an unencrypted [crash dump](/docs/third-party/claude-desktop/data-storage#crash-files) in the application data directory, and the dump can hold conversation text or a credential.
* **Is local history kept separate for each organization?** No. Claude Desktop keeps conversation history in the application data directory of the operating system account in use on the device, and it does not divide that history by the Claude for Government organization or tenant the user signs in to. A user who is moved to another organization, or who signs in to a second tenant from the same operating system account, sees the same conversations and projects as before. The Claude Desktop [configuration reference](/docs/third-party/claude-desktop/configuration#deploymentorganizationuuid) lists a `deploymentOrganizationUuid` key that separates local data by organization in other deployments. That key does not apply to Claude for Government, so leave it out of your [configuration profile](/docs/government/deploy-desktop/configure#deploy-to-your-fleet).
* **Projects.** A project in Claude for Government is stored in the application data directory on the user's own device, together with any instructions, links, and folder references the user adds to it. Files added to a project stay on the user's local disk; there is no service-side project store, and files are not vectorized or indexed. Claude reads them directly from disk on demand with its file tools. The project's [memory](/docs/third-party/claude-desktop/data-storage#memory) carries short notes between sessions, such as preferences and decisions. Content Claude reads from those files is handled like the rest of the conversation: inference requests pass through the Claude for Government service to the model endpoint but are not retained.
* **Can the local data location be changed for backup or sync?** The application data directory cannot be moved. It is fixed for each user, outside the Windows roaming profile, and conversations and projects do not sync between devices. To back up a user's data or move it to a new device, copy [the folders that hold it](/docs/third-party/claude-desktop/move-to-new-device#copy-the-data-to-the-new-device) with your endpoint management tools. On the new device, the copy replaces any Claude Desktop data already there. To clear a user's data from a device, see [Removing data](/docs/third-party/claude-desktop/data-storage#removing-data).
* **Can users export their data to another device?** Yes, where an administrator turns on [**Export and import between computers**](/docs/government/config/settings#export-and-import-between-computers), which is off by default. The user saves an unencrypted [zip file of their computer account's Claude Desktop data](/docs/government/desktop/import#whose-data-the-zip-file-holds), and any user in the same tenant who has the setting on can import it. The file doesn't pass through the Claude for Government service, which keeps no record of exports or imports. If you set a [**Telemetry endpoint**](/docs/government/config/settings#telemetry-endpoint), your collector gets a `custom3p_device_transfer_completed` log record for each saved export and finished import, with the user, the direction, and the number of sessions. It gets none while [**Application event level (Claude Desktop)**](/docs/government/config/settings#application-event-level-claude-desktop) is **Off**.
* **Can administrators have idle conversations deleted automatically?** The Config page has no setting for this. The [session retention keys](/docs/third-party/claude-desktop/data-storage#automatic-deletion-of-idle-sessions) of other Claude Desktop deployments, such as `chatSessionRetentionDays`, do not apply to Claude for Government, so leave them out of your [configuration profile](/docs/government/deploy-desktop/configure#deploy-to-your-fleet). Users can [delete inactive chats and Cowork tasks in bulk](/docs/third-party/claude-desktop/data-storage#how-users-free-up-disk-space).

**Can administrators place a legal hold on conversations?** No. The admin portal has no hold, and no setting stops users from deleting their own history. To keep a copy of a user's history, [back up the user's data](#can-the-local-data-location-be-changed-for-backup-or-sync). For data from the web app, see [Records from the web app](/docs/government/moving-from-web#records-from-the-web-app).

### Web search and web fetch

Web search is operated by Anthropic inside the Claude for Government FedRAMP High boundary, and the search provider's API is the one case where traffic egresses that boundary. Web search is built in and does not require obtaining a separate connector. Before search is enabled, an administrator must acknowledge a disclosure covering this data flow when enabling the **Web search** card on the [Config](/docs/government/config/settings#web-search) page. By default, users approve each query before it is sent, and Claude transforms it into a generic, de-identified search request and shows the user the exact text. The **Require approval for each search** setting is on by default. Anthropic has a zero-data-retention agreement with the search provider. The [Web search and web fetch](/docs/third-party/claude-desktop/web-tools) page covers how web search is configured in other Claude Desktop deployments; the Claude for Government search path described here is specific to this deployment.

In Chat and Cowork, every web page fetch is checked against your egress allowlist before the request is made, and redirects are re-checked against the allowlist on each hop. See [Web search and web fetch](/docs/third-party/claude-desktop/web-tools). Allowlist entries match by name, not by the address a name resolves to; see **Allowed network hosts** on the [Config](/docs/government/config/settings#allowed-network-hosts) page.

### Chat and Cowork differences

Chat and Cowork share one list of projects. Projects are not shared between users. Chat conversations in a project can read the project's [memory](/docs/third-party/claude-desktop/data-storage#memory). See [Data storage and retention](#data-storage-and-retention) for where project contents are stored.

Artifacts are available in both Chat and Cowork. An artifact is an interactive page that Claude writes and the Claude Desktop application displays on the user's device, outside the sandbox, so artifacts remain available even when **Advanced file analysis in Chat** is off.

The designs and decks that users make with [Design and Slides](/docs/government/desktop/design-and-slides) open on the user's device, outside the sandbox, and Claude Desktop stores them in the [application data directory](#data-storage-and-retention).

In Chat and Cowork, Claude creates files on the user's device in places such as these:

* A folder the user attached to a Cowork task.
* The working folder that each task or conversation has inside the [application data directory](#data-storage-and-retention).
* For artifacts, the user files directory (default `~/Claude`).

A user who wants results in a particular folder attaches that folder to the task and asks Claude to save the files there. Shell commands run inside the sandbox virtual machine, and on the device they can write only to the attached folders and the task's working folder. A file that a command writes anywhere else in the virtual machine, for example under `/tmp`, does not appear in any folder on the device. See [Chat in Claude Desktop](/docs/third-party/claude-desktop/chat#what-a-chat-conversation-can-reach) for what a Chat conversation can reach, and [User identity and local data](/docs/third-party/claude-desktop/data-storage) for the folder layout.

## Claude Code command-line tool

The answers below cover the standalone Claude Code command-line tool when it signs in through Claude for Government, as [Connect Claude Code to Claude for Government](/docs/government/deploy-claude-code/configure) describes. For Code sessions inside Claude Desktop, see [Code in Claude Desktop](#code-in-claude-desktop). For settings that govern the tool, such as [**Shell command sandbox**](/docs/government/config/settings#shell-command-sandbox), see [Claude Code](/docs/government/config/settings#claude-code) on the Available settings page.

* **Which domains does Claude Code need to reach?** The Claude for Government gateway address in the managed settings from [Connect Claude Code to Claude for Government](/docs/government/deploy-claude-code/configure#the-managed-settings), over HTTPS on port 443, for sign-in, organization settings, and model inference. Sign-in finishes in the user's browser, which needs the Claude for Government host, its sign-in service, and your agency's identity provider, as for Claude Desktop. Claude Code also reaches, from the user's device, the address of each connector an administrator applies to **Claude Code** on the **Connectors** card, and that connector's sign-in service when it uses OAuth. The managed settings from [Connect Claude Code to Claude for Government](/docs/government/deploy-claude-code/configure#before-sign-in) turn off Claude Code's background connections before sign-in (release notes, update checks, and the official plugin marketplace).
* **Does Claude Code send telemetry to Anthropic?** No. The managed settings in [Connect Claude Code to Claude for Government](/docs/government/deploy-claude-code/configure#the-managed-settings) turn off Claude Code's usage telemetry and error reporting to Anthropic from the first launch, and the organization's settings keep them off after sign-in.